Loading

Building your first managed agent

Lesson 128 min
Loading

Building your first managed agent

If you've built an agent loop by hand, you know the drill: while loops, stop reason switches, tool executions. That works, and for a lot of features it's actually the right shape. But sometimes that loop is going to run for a very long time — minutes, maybe even hours — across many tools, with state to keep, files to write, and work to resume after a network hiccup. At that point, you don't want to run the loop on your server. You want to delegate it. That's what managed agents are.

What is a managed agent?

A managed agent is an agent loop that runs on Anthropic's infrastructure instead of yours. You describe the agent once, you give it an environment to work in, and you start a session. Anthropic runs the loop, and you just stream the events back out as it works.

Managed agents are enabled by default for every API account — no special access needed.

The four primitives

There are four primitives, and they come in order:

  1. Agent — the persona: model, system prompt, and toolset. This is reusable across many runs.
  2. Environment — where the agent runs: cloud or self-hosted, networking config, and so on.
  3. Session — a single run of an agent inside a certain environment. The session is the unit of work.
  4. Events — the messages flowing in and out: the agent's actions, the tool calls, the results, the replies.

Here's how the pieces fit together: your app talks to a session, the session drives work inside the environment, and everything that happens flows back out through the event stream:

Architecture diagram showing an agent connected to a Session, which drives an Environment, with results flowing back through an Event Stream to your app

Notice the shift here: you're not running a while loop. You're sending events and reading events.

The smallest possible managed agent

Let's build the smallest managed agent that does something useful: create a file in the temp drive, count its lines, and report back.

For tools, we'll use the agent toolset — Anthropic's bundled file, bash, and web tools. They work fine for this task, so we don't have to define any tools ourselves.

Step 1: Create the agent

First, we create the agent. Note the agent toolset defined right in the tools array — that's the bundled toolset:

python
import anthropic

client = anthropic.Anthropic()

agent = client.beta.agents.create(
    name="Line Counter",
    model="claude-opus-5",
    system="You are a helpful agent that completes small file tasks.",
    tools=[
        {"type": "agent_toolset_20260401", "default_config": {"enabled": True}}
    ],
)

Remember: the agent is reusable. Create it once and run it across many sessions.

Step 2: Create the environment

Next, the environment. It defines the sandbox your agent runs in: cloud, with limited networking. With limited, the sandbox and the web tools reach only the hosts you list in allowed_hosts. This task needs no network, so we list none. Use unrestricted only when the agent must reach sites you can't list in advance. Each session gets its own sandbox, and that's where the file gets written:

python
environment = client.beta.environments.create(
    name="line-counter-env",
    config={
        "type": "cloud",
        "networking": {"type": "limited"},
    },
)

Step 3: Create the session

Then we create a session with our agent and environment, plus an optional title. The session is the unit of work:

python
session = client.beta.sessions.create(
    agent=agent.id,
    environment_id=environment.id,
    title="Count lines demo",
)

Step 4: Open the stream, then send the kickoff

Now we open the event stream — and notice that we do this first. The stream only delivers events that occur after it opens, so always open it before sending the kickoff message. Then we send the user message into the live stream:

python
with client.beta.sessions.events.stream(session_id=session.id) as stream:
    # Stream is open — now send the kickoff
    client.beta.sessions.events.send(
        session_id=session.id,
        events=[
            {
                "type": "user.message",
                "content": [
                    {
                        "type": "text",
                        "text": "Create a file in the temp directory, "
                                "count its lines, and report back.",
                    }
                ],
            }
        ],
    )

Notice it's events — plural. Events are how everything flows in this API.

Step 5: Consume the stream

Finally, we consume the stream, still inside the with block from step 4. There are three event types that matter for this demo:

  • agent.message — Claude's text
  • agent.tool_use — what tool Claude picked
  • session.status_idle — the agent has stopped and is waiting for input

This demo stops at the first idle event. In your own app, check event.stop_reason.type before you treat the work as done: end_turn means the agent finished its turn or you interrupted it, and requires_action means a tool call needs an answer from you.

python
    for event in stream:
        if event.type == "agent.message":
            for block in event.content:
                if block.type == "text":
                    print(block.text, end="", flush=True)
        elif event.type == "agent.tool_use":
            print(f"\n[tool] {event.name}")
        elif event.type == "session.status_idle":
            print("\n--- Agent done ---")
            break

Run it, and the output is the agent reasoning out loud — actual text, the tools it picks, and a final answer. All of it running inside Anthropic's container, not yours:

Terminal output of the managed agent run: agent, environment, and session IDs are created, then the event stream shows the agent writing the file, running its tools, and reporting that the file contains 3 lines

The trade

Usually with agents, we have our own loop where we have to control everything. With managed agents, you delegate that loop, the sandbox, and the resumability — and just consume the event stream as it comes in. The session's event history is stored on the server. So if your connection drops, open a new stream, list the past events to see what you missed, and skip any live event the list already returned. See Reconnect without missing events for the code.

In a production app, this is the shape for long-running, file-touching, "go organize this for me" tasks. Picture a file share cleanup: a managed agent reads a target directory structure spec, walks the messy incoming folder, moves files into the right project folders, archives duplicates and zero-byte garbage, and flags anything it can't confidently place — all in a session that can run for minutes against thousands of files. Here's what that looks like in a real app — a fileshare cleanup dashboard streaming the agent's activity live as it sorts, archives, and flags files:

A fileshare cleanup web app powered by a managed agent, showing the folder tree being organized alongside a live activity feed of the agent's events as it moves and archives files

Recap

  • Managed agents are the agent loop, run for you — on Anthropic's infrastructure instead of your server.
  • The flow is: create an agent, create an environment, create a session, send events in, and stream events out.
  • The agent (model, system prompt, toolset) is reusable across runs; the session is a single run; events are how everything flows.
  • Open the event stream before sending your kickoff message — it only delivers events that occur after it opens.
  • Watch for three events: agent.message (text), agent.tool_use (tool picks), and session.status_idle (stopped and waiting for input, with stop_reason.type saying why).
  • Reach for managed agents when the loop would run too long, do too much, or need to survive a hiccup. Reach for a manual loop when you want full control.