Loading
Loading

Built-in tools

You can build your own custom tools, but some capabilities are common enough that Anthropic ships them pre-built. You don't write the code. You don't host the sandbox. You just declare the tool, and Anthropic runs it.

Server tools: declared by you, run by Anthropic

Anthropic provides server tools that run on their infrastructure. You don't execute these — Anthropic does. That means you don't need an agent loop for these calls. Claude calls the tools on its own, and the result comes back inside the same response.

The main ones are:

  • Web search — searches the internet and returns results with citations
  • Code execution — writes and runs Python in a sandbox
  • Web fetch — retrieves full content from URLs

Two server tools in one file

Let's check out some of the big ones in one file: two messages.create calls, one with web search and one with code execution.

python
import anthropic

client = anthropic.Anthropic()

# Call 1: web search — Anthropic runs the search server-side
search_response = client.messages.create(
    model="claude-opus-5",
    max_tokens=1024,
    tools=[{"type": "web_search_20260209", "name": "web_search"}],
    messages=[
        {"role": "user", "content": "What is Anthropic's latest model release? Answer in one sentence."}
    ],
)

for block in search_response.content:
    if block.type == "server_tool_use":
        print(f"Tool call: {block.name} — {block.input}")
    elif block.type == "text":
        print(block.text)

# Call 2: code execution — Claude writes and runs Python in a sandbox
code_response = client.messages.create(
    model="claude-opus-5",
    max_tokens=1024,
    tools=[{"type": "code_execution_20260120", "name": "code_execution"}],
    messages=[
        {"role": "user", "content": "Calculate the mean and standard deviation of [1, 2, 3, 4, 5, 6, 7, 8, 9, 10]"}
    ],
)

for block in code_response.content:
    if block.type == "server_tool_use":
        print(f"Tool call: {block.name} — {block.input}")
    elif block.type == "bash_code_execution_tool_result":
        print(f"stdout: {block.content.stdout}")
    elif block.type == "text":
        print(block.text)

Two things to notice:

  1. There's no agent loop here. We don't switch on stop_reason. We don't push tool results back. Anthropic runs the tool server-side, and the response already contains the result.
  2. The response has new block types. A server_tool_use block for the tool call, a code execution tool result block for the output, plus the regular text blocks.

Running it

For web search, you'll see Claude's tool call printed, then a one-sentence answer about the latest model release with the search citations folded in.

For code execution, you'll see the actual Python Claude wrote, the stdout from the sandbox running it, and a final text answer.

We didn't have to spin up a search crawler. We didn't run a Python sandbox. We declared two tools and got both for free.

The other category: client tools

Worth knowing the other category exists. Client tools run where your code runs. Anthropic publishes their schemas and trains Claude on them, so you don't have to define the schema yourself. Two examples:

  • Memory — Claude reads and writes memory across sessions
  • Bash — a persistent bash shell so Claude can execute commands

They have the same shape as a custom tool, but the schema is built into Claude. Your code still runs them: for memory, four of the SDKs ship a helper that handles Claude's memory calls against storage you provide, and for bash, your application runs the shell itself.

Why this matters in production

In a production app, this is the shortest path to features that would otherwise take weeks. Web search can power a fact-check endpoint that verifies every numeric and regulatory claim in a draft against the live web.

One reminder, though: just because something is validated on the internet doesn't mean it's true. Always double-check Claude's work.

Recap

  • Server tools — web search, code execution, web fetch — are declared in your tools array. Anthropic runs them.
  • You get the result in the same response, with no agent loop required. Look for server_tool_use and tool result blocks alongside the regular text blocks.
  • Client tools like memory and bash run where your code runs. The schema is built into Claude, four of the SDKs ship a helper for memory, and for bash, your code runs the shell.
  • The "hosted by Anthropic" idea scales all the way up: managed agents apply it to the entire agent, not just one tool.