Loading

Choosing the right model

Lesson 35 min
Loading

Choosing the right model

You're shipping an app with Claude. Which model do you pick? If you default to the smartest one, your API bill will surprise you. Pick the cheapest one, and the output might not hold up. Each model has different trade-offs, and picking the right one affects both quality and cost.

The model tiers

Anthropic currently offers four model tiers, and you choose between them with the model parameter in your API call.

  • Claude Fable is our most capable model yet — a new tier that sits above Opus, built for your toughest challenges. It comes at a higher cost than Opus, so reserve it for work where that extra capability is worth paying for. The current Fable model is Claude Fable 5.1 (claude-fable-5-1).
  • Claude Opus is the most capable of the three core model families, but also the slowest and highest cost of the three. Use it for deep reasoning, complex analysis, multi-step coding, and nuanced writing. The current Opus model is Claude Opus 5 (claude-opus-5).
  • Claude Haiku is the fastest and lowest cost, optimized for speed and cost efficiency rather than maximum intelligence. Use it for high-volume, low-complexity work like classification, extraction, and routing. The current Haiku model is Claude Haiku 4.5 (claude-haiku-4-5).
  • Claude Sonnet sits in the sweet spot: a balanced combination of intelligence, speed, and cost that works well for most production work. The current Sonnet model is Claude Sonnet 5 (claude-sonnet-5).

Start with a simple evaluation

Before you write production code, set up a simple evaluation: a set of example inputs that you run through each model and score against what good output means for your use case. You don't need anything fancy — 20 or 30 representative examples from your actual workload is enough to start.

Then work your way up the tiers:

  1. Run your examples through Haiku first. If the quality holds, you're done — and you just saved a lot of money.
  2. If it doesn't, step up to Sonnet.
  3. Only reach for Opus when the task needs it.

Comparing the tiers side by side

Let's see the difference between the tiers, not just talk about it. We'll send the same prompt through all three models and watch the latency and token counts:

python
models = ["claude-haiku-4-5", "claude-sonnet-5", "claude-opus-5"]

for model in models:
    response = client.messages.create(
        model=model,
        max_tokens=300,
        messages=[{"role": "user", "content": prompt}],
    )
    print(model, response.usage)

Two things are going on here:

  • The loop swaps the model field on each request. Same prompt, same max tokens — only the model changes.
  • response.usage gives you the input and output tokens straight back from the API, which is what your bill is calculated on.

Run it and you'll see three models and three sets of numbers. Opus takes the longest and reads the most polished — but for a two-sentence definition, that polish is wasted. Sonnet tightens the writing up a little. And Haiku comes back, often in under a second, with a very competent two-sentence answer. It's honestly perfect for this kind of scenario.

And that's the whole point: the right model is the cheapest one whose output you'd actually ship. For a definition, Haiku is plenty. For drafting a regulatory response, you'd run the same comparison and probably end up on Opus. The eval is the same shape every single time.

Routing different work to different models

In a real app, you'd route different kinds of work to different models inside the same endpoint. Take an operations dashboard with a document processing route:

  • Every incoming file gets classified with Haiku.
  • Client updates get drafted with Sonnet.
  • Only RFP responses reach for Opus.

One queue, three models, picked per task.

Recap

  • Anthropic offers four model tiers: Fable for the highest available capability, Opus for hard problems, Sonnet for daily work, and Haiku for volume.
  • Set up a simple evaluation — 20 or 30 representative examples from your real workload — before writing production code.
  • Run the eval from Haiku upward and stop at the cheapest model whose output you'd actually ship.
  • response.usage reports input and output tokens, which is what your bill is based on.
  • In production, route different tasks to different models inside the same endpoint instead of picking one model for everything.