Claude Academy
AI Fluency
Products
Resources
Search
Loading
AI Fluency
Products
Resources
Courses
Quiz 1 of 1 · Claude Platform 101
Claude Platform 101 quiz
Academy
/
Courses
/
Claude Platform 101
Claude Platform 101
Claude Platform 101 quiz
Quiz
3 min
Loading
Previous lesson
Building with Claude Code
Up next
Completion badge
Quiz 1 of 1 · Claude Platform 101
Claude Platform 101 quiz
What is the Claude Platform?
What is the Claude Platform?
Your first API call
Choosing the right model
Teaching your agent
The agent loop explained
What is tool use?
What is thinking?
Extending your agent
Built-in tools
Skills
MCP
Context management
Managed Agents
What are managed agents?
Building your first managed agent
Building with Claude Code
Building with Claude Code
Quiz
Claude Platform 101 quiz
Quiz
Completion badge