Loading
Loading

Skills

Skills are folders of instructions, scripts, and resources that Claude loads dynamically to improve performance on specialized tasks. At the core of every Skill is a SKILL.md file — a packaged set of instructions you upload once and then attach to any messages.create call. You're teaching Claude how you do something: your status report format, your review checklist, your release notes. Claude reads the Skill, follows the procedure, and produces output in your shape.

Skills vs. tools

It's worth being clear on the difference, because the two solve different problems:

  • Tools connect Claude to data and actions. "Look up this code section," "send this email" — Claude calls the tool, and something else runs.
  • Skills teach Claude a procedure. "Generate the daily status report following this template" — it's a playbook Claude reads and follows, which sometimes means running bundled scripts itself.

A simple way to remember it: tools are about what Claude can do, while Skills are about how you want it done.

Side-by-side comparison of tools and Skills: tools connect to data, take actions, and run code — what Claude can do; Skills teach a procedure with just instructions, no code runs — how you want it done

One more thing worth knowing: Skills don't load fully into context on startup. Only the name and description load at first. When your agent decides a Skill is relevant, it then loads the full Skill into context. That keeps your context lean even when many Skills are available.

Uploading a Skill

Skills are uploaded once to your workspace, then referenced by ID. You can upload directly on the Claude Platform, or do it programmatically:

python
import anthropic
from anthropic.lib import files_from_dir

client = anthropic.Anthropic()

skill = client.skills.create(
    display_name="Status Report Generator",
    files=files_from_dir("status-report-skill"),  # folder containing SKILL.md
)

print(skill.id)  # reference this ID in future requests

For this example, I want a status report generator. All the rules for what makes a good status report — sections, tone, how to summarize, how to handle blockers — live in a Skill packaged ahead of time. The activity log itself is just a string passed in at request time.

Attaching a Skill to a request

Skills attach to a request through the container configuration — a skills array inside the container, where each entry names a skill_id and version. Here's the full call for the status report generator:

python
response = client.messages.create(
    model="claude-opus-5",
    max_tokens=4096,
    container={
        "skills": [
            {
                "type": "custom",
                "skill_id": skill.id,
                "version": "latest",
            }
        ]
    },
    tools=[
        {
            "type": "code_execution_20250825",
            "name": "code_execution",
        }
    ],
    messages=[
        {
            "role": "user",
            "content": f"Generate the daily status report from this activity log:\n\n{activity_log}",
        }
    ],
)

A few things worth pointing out:

  • We're calling the standard client.messages.create, with no beta header. Skills are generally available on the Claude API, so the skills-2025-10-02 beta header is no longer required; requests that still send it continue to work unchanged.
  • container.skills is where the Skill attaches. It's a list, so you can layer multiple Skills onto one call.
  • Code execution is turned on here too. It's required: on the API, Skills run inside the code execution tool's container, which is what lets Skill procedures do real work — like running scripts in a terminal.

Running it

The output is a status report formatted exactly the way the Skill says to format it. Sections, tone, blocker handling — all of it comes from the SKILL.md file you uploaded. The user prompt is one line; the procedure lives in the Skill.

Terminal output of the generated daily status report, with Done and Blockers sections and a summary formatted by the Skill

In a production app, this is how a team standardizes output across an entire feature. With this daily status report endpoint, every PM gets the same structure, the same tone, the same sections, in the same order — without anyone copy-pasting a template into a prompt.

A project management app with a Daily reports page, where each project's activity log has a one-click Generate report button backed by the Skill

Recap

  • Skills package your procedures. A SKILL.md file (plus any scripts and resources) teaches Claude how you want something done.
  • Tools vs. Skills: tools are about what Claude can do; Skills are about how you want it done.
  • Skills load progressively. Only the name and description load at startup; the full Skill loads into context when the agent decides to use it.
  • Upload once with client.skills.create, then attach with container.skills on any messages.create call — a list, so you can layer multiple Skills.
  • Pair with code execution when the Skill's procedure needs to do real work.
  • Reach for a Skill when the how matters as much as the what.