Loading

The agent loop explained

Lesson 47 min
Loading

The agent loop explained

You've made API calls, but a single call only returns one response. If you want to automate a workflow, Claude needs to act, look at the result, decide what's next, and keep going. That pattern is what people mean when they talk about agentic workflows.

What an agent actually is

An agent is an autonomous version of Claude, running both sides of the messaging loop without a human in the middle. An agent receives a task, picks a tool, and executes code in a loop until Claude decides the task is done.

The easiest way to implement an agent loop looks like this:

  1. Send a message to Claude with tools available.
  2. Claude responds with either a final answer or a request to use a tool you defined.
  3. Your code executes that tool.
  4. You send the result back to Claude.
  5. Repeat as long as the stop reason is tool_use. end_turn means Claude is done, and any other stop reason also ends the loop.

Think of it as a conversation where the turns alternate: the user kicks things off, the agent calls a tool, the tool returns a result, and the agent keeps going until it has an answer.

A minimal working example

To see this loop run end to end without dragging in a database or a UI, we'll wire up a fake tool called get_weather and ask Claude what to wear in Austin today. Claude has no way to know the weather on its own, so it has to call the tool, read the result, and then give you an answer.

Here's the whole script:

python
import anthropic

client = anthropic.Anthropic()

# The tools array tells Claude what's available:
# a name, a description, and a JSON schema for the inputs.
tools = [
    {
        "name": "get_weather",
        "description": "Get the current weather for a city.",
        "input_schema": {
            "type": "object",
            "properties": {
                "city": {
                    "type": "string",
                    "description": "The city to get weather for",
                }
            },
            "required": ["city"],
        },
    }
]

# run_tool is just a hardcoded lookup.
# In a real app, this would hit your database, an API, whatever.
def run_tool(name, tool_input):
    if name == "get_weather":
        return f"Weather in {tool_input['city']}: 95F, sunny"
    raise ValueError(f"Unknown tool: {name}")

messages = [
    {"role": "user", "content": "What should I wear in Austin today?"}
]

# The agent loop. Each iteration sends messages to Claude
# and switches on the response's stop reason.
while True:
    response = client.messages.create(
        model="claude-sonnet-5",
        max_tokens=1024,
        tools=tools,
        messages=messages,
    )

    if response.stop_reason == "end_turn":
        # Claude is done. Print the final text and break.
        for block in response.content:
            if block.type == "text":
                print(block.text)
        break

    elif response.stop_reason == "tool_use":
        # Find the tool use blocks in the response and run each one.
        tool_results = []
        for block in response.content:
            if block.type == "tool_use":
                result = run_tool(block.name, block.input)
                tool_results.append(
                    {
                        "type": "tool_result",
                        "tool_use_id": block.id,
                        "content": result,
                    }
                )

        # Push the assistant's response and our tool results
        # back into messages, then loop again so Claude can answer.
        messages.append({"role": "assistant", "content": response.content})
        messages.append({"role": "user", "content": tool_results})

    else:
        # Any other stop reason, such as max_tokens or refusal.
        # Nothing in messages has changed, so stop here. Looping
        # again would pay for the same request over and over.
        print(f"Stopped early: {response.stop_reason}")
        break

Three pieces to notice:

  • The tools array tells Claude what's available: a name, a description, and a JSON schema for the inputs.
  • run_tool is just a hardcoded lookup. In a real app, this would hit your database, an API, whatever.
  • The loop is the agent loop. Each iteration sends the messages to Claude and switches on the response's stop reason. On end_turn, Claude is done, so print the final text and break. On tool_use, find the tool use blocks, run each one, push the assistant's response and your tool results back into messages, and loop again so Claude can answer. On anything else, print the stop reason and break.

Don't leave out that last branch. Without it, a reply that's cut off at max_tokens adds nothing to messages, so the loop sends the same request again and you pay for it every time. The docs list every stop reason and what to do about it.

Running it

When you run the script, you'll see two turns:

  1. Turn one: the stop reason is tool_use. Claude requests get_weather for Austin, and your code returns the temperature and conditions.
  2. Turn two: the stop reason is end_turn, and Claude tells you to wear something light and breathable.

Terminal output of the agent loop: turn 1 stops with tool_use and calls get_weather for Austin, then turn 2 stops with end_turn and Claude prints its final clothing recommendations

Two API calls, one tool execution, one final answer. That's the entire loop. Everything you build with the Claude API is going to be similar to this.

The same loop in production

In a real environment, this same loop powers something like an auto-review endpoint: a compliance agent that reads a structural report, looks up the relevant building codes via a tool, and writes risk findings back to the database one by one as it works.

A compliance review dashboard listing uploaded structural reports, each with a Run auto-review button that kicks off the agent

The shape of the loop is identical to what you just ran. The differences are:

  • Real tools instead of a mock weather lookup.
  • Results stream back to the UI as server-sent events.
  • Findings get persisted to a risk-finding table.

The review trace of a running compliance agent: dozens of tool calls searching the building-code library and looking up specific code sections as the loop iterates

Recap

  • An agent is Claude in a loop: observe, decide, act, repeat.
  • The loop is simple: send messages with tools, run any tool Claude requests, feed the result back, and stop when the stop reason is anything but tool_use.
  • You own the loop and the tools. Claude owns the reasoning.
  • The same loop shape scales from a mock weather demo to a production compliance agent — only the tools and plumbing change.
  • When you don't want to own the loop, managed agents run this exact loop for you on Anthropic's infrastructure.