Loading

What are managed agents?

Lesson 117 min
Loading

What are managed agents?

Claude Managed Agents is a suite of APIs for building and deploying agents at scale. You define agents with specific tools, personas, and capabilities. You configure sandbox environments with the right packages and network controls. Then you fire off sessions from your own application, and Claude does the work inside an isolated container with full file system access, bash execution, and web search.

The agent loop, hosted for you

Under the hood, this is an agent loop: Claude reasons, calls a tool, reads the result, and repeats until the job is done. If you've built agents before, you've probably written this kind of loop yourself. Managed agents takes that same loop and hosts it on Anthropic's infrastructure, so you don't have to run it.

You'll find Managed Agents in its own section of the Claude Console.

The best way to understand what this unlocks is to walk through a few examples.

Example 1: A Kanban board that does the work

Picture a Kanban board sitting on top of managed agents. You drag a ticket into the "in progress" column, and that fires off a session automatically. Say the ticket reads "optimize website performance." Here's what happens:

  1. Your back end creates a session.
  2. The session points to an environment you configured with Lighthouse and Puppeteer pre-installed.
  3. Your GitHub repo gets mounted into the container.

Now Claude has the codebase, the tools, and a rubric that defines what done looks like:

  • Lighthouse score above 90
  • No render-blocking resources
  • All images lazy loaded

Claude runs the audit, then starts compressing images, inlining CSS, and deferring scripts. Every tool call streams back to the board in real time through the event stream, so you can watch the work as it happens.

Then the rubric kicks in. A separate grader, running in its own context window, evaluates the output against your criteria. Claude reads that feedback, goes back in, fixes what it missed, and resubmits. In the demo, that loop takes the Lighthouse score up to 96.

One more thing: you can drag a second ticket over while the first is still running. Two sessions, two containers, two separate tasks running in parallel.

Example 2: A recurring research agent with memory

Here's a different shape of agent: one whose job is to track prices and plan changes across every SaaS tool your company pays for, with a report ready before stand-up.

On each run, the agent:

  • Searches the web for current pricing pages, checks for plan tier changes, and flags new features that might affect your contracts
  • Runs a cost analysis in Python inside the sandbox
  • Uses an Excel spreadsheet skill and writes an executive summary
  • Posts a link to Slack and creates a review task in Asana, both through MCP servers

The agent also reads from and writes to a memory store. Before it starts, it checks what it found last week. After it finishes, it stores what changed. So next Monday's report can say "compute costs are 15% lower since last week" instead of listing the same static pricing data every time.

Example 3: Incident response with multiple agents

Now imagine an alert fires from your monitoring stack. A custom tool on your back end receives the alert payload and sends it into a new session as a tool result. This session uses multi-agent coordination:

  • A coordinator agent receives the alert and delegates to three specialists.
  • Each specialist runs in its own context window on the same shared file system.
  • The specialists report back, and the coordinator synthesizes their findings into a single incident summary.

Before the summary goes to Slack, the permissions policy fires. You see the draft on screen, approve it, and the message goes out. Sensitive actions wait for a human.

Memory ties all of this together. The coordinator checks past incidents in the memory store and flags a pattern: "this looks like the DNS resolution issue from two weeks ago that was caused by a misconfigured TTL." The next time a similar alert fires, the agent starts with that context instead of diagnosing from scratch.

The building blocks

Across these examples, managed agents gives developers the tools to deliver a fully managed, stateful agent experience built on:

  • Agents — definitions with specific tools, personas, and capabilities
  • Sessions — individual runs you fire off from your own application
  • Environments — sandboxes with the right packages and network controls
  • Tools — including custom tools on your back end
  • MCP — connections to services like Slack and Asana
  • Memory — a store the agent reads before starting and writes to when done
  • Outcomes — rubrics and graders that define and check what done looks like
  • Multi-agent coordination — coordinators delegating to specialists

Recap

  • Claude Managed Agents is a suite of APIs for building and deploying agents at scale, hosted on Anthropic's infrastructure.
  • It runs the familiar agent loop — reason, call a tool, read the result, repeat — inside an isolated container with file system access, bash execution, and web search.
  • Sessions run in environments you configure, work in parallel, and stream tool calls back to your app in real time.
  • Rubrics and separate graders let you define success criteria; Claude iterates until it meets them.
  • Memory, MCP servers, custom tools, permissions policies, and multi-agent coordination round out the stateful agent experience.
  • You define what done looks like. Claude works until it gets there.