Loading
Loading

What is thinking?

Some tasks need more than a quick answer. Claude can work through a problem before responding — a feature called extended thinking. In this lesson, we'll look at what thinking is, how it works, and when it actually helps.

Here's the failure mode we're trying to avoid. Ask a model a multi-step question and have it answer immediately, and it can confidently get it wrong:

What is extended thinking?

Extended thinking lets Claude reason step by step before producing a final response. When it's enabled, Claude generates internal reasoning tokens — often called a chain of thought — and then delivers the answer. The reasoning isn't hidden: you can see it in the response alongside the final text.

Adaptive thinking on Claude Opus 5

On Opus 5, thinking is adaptive and on by default. There's no token budget to pick: Claude decides dynamically when to think and how much.

To control how much Claude thinks, use the effort parameter. One gotcha: it goes inside output_config, not next to the thinking block. The levels are:

  • low
  • medium
  • high (the default)
  • xhigh (extra high)
  • max

When to use it (and when to skip it)

Extended thinking helps with:

  • Math and multi-step logic
  • Code debugging
  • Regulatory analysis
  • Anything that involves trade-offs or comparing options

Skip it for simple classification, extraction, or boilerplate. For those tasks it just adds latency and cost without actually improving the results.

Thinking in action

Let's see it work. Here's an agent loop with one weather tool, and we'll ask Claude to plan a road trip out of San Francisco — two stops, weighing weather and drive time. That's a real trade-off, the kind of question where thinking earns its keep.

python
import anthropic

client = anthropic.Anthropic()

weather_tool = {
    "name": "get_weather",
    "description": "Get the current weather for a city.",
    "input_schema": {
        "type": "object",
        "properties": {
            "city": {"type": "string", "description": "City name"}
        },
        "required": ["city"],
    },
}

response = client.messages.create(
    model="claude-opus-5",
    max_tokens=16000,
    thinking={"type": "adaptive", "display": "summarized"},  # summarized = return the reasoning text
    output_config={"effort": "high"},  # low | medium | high | xhigh | max
    tools=[weather_tool],
    messages=[
        {
            "role": "user",
            "content": "Plan a road trip out of San Francisco with two stops, "
                       "weighing weather and drive time.",
        }
    ],
)

When you run this, the output is more interesting than usual. You'll see thinking blocks where Claude works through the trade-offs, followed by tool calls to check each city, and finally a text block with the actual recommendation.

The reasoning is visible — that's the whole point.

Why this matters in production

In a production app, this is the difference between an agent that finds problems one at a time and an agent that connects them. Take a compliance review app: toggling adaptive thinking on the auto-review call lets the agent reason across report sections — catching things like a wind load spec in section three that conflicts with the material spec elsewhere in the document.

Recap

  • Extended thinking gives Claude room to reason before it answers, and the reasoning is visible in the response.
  • On Opus 5, adaptive thinking is on by default — no token budget needed. Add "display": "summarized" to see the reasoning in the response.
  • Dial the depth with the effort parameter inside output_config: low, medium, high (default), xhigh, or max.
  • Use it for hard, trade-off-heavy problems. Skip it for simple ones — there it just costs latency and tokens.