Loading
Loading

What is tool use?

Your existing workflows rely on a lot of different technologies — project management software, databases, files. Claude can't just check these things itself. Instead, it relies on tools, which give Claude access to external data and actions.

What a tool is

Simply put, a tool is a function you define and expose to Claude. You describe what it does and what inputs it takes, and Claude decides when to call it.

Here's the key thing to internalize: Claude doesn't execute the tool — your code does. The flow looks like this:

  1. Claude requests a tool call.
  2. Your code executes the function.
  3. The result goes back to Claude, and it keeps going.

How tools are defined

Tools are JSON schemas with three parts: a name, a description, and an input schema. You pass them to Claude in the request body as a tools array.

The description is what Claude reads to decide whether to call the tool. If you write a vague description, you get bad tool use. This is the number one reason agents misfire or don't grab the tools that are available to them. Be specific.

Here's what a tool definition looks like:

json
{
  "name": "lookup_building_code",
  "description": "Look up a specific building code section by its identifier. Returns the full text of that code section.",
  "input_schema": {
    "type": "object",
    "properties": {
      "section": {
        "type": "string",
        "description": "The building code section to look up"
      }
    },
    "required": ["section"]
  }
}

So what happens when we use this? Say we send an agent a compliance report. On the first turn, Claude comes back with stop_reason: "tool_use" — that's our signal. Here's what that response looks like:

An API response with stop_reason set to tool_use, containing a tool_use content block that names the tool and the input Claude wants to call it with

Our loop calls lookup_building_code with the parameter Claude requested, then feeds the result back as a tool result — a user message containing a tool_result block tied to the tool call's id:

A user message containing a tool_result block with the tool_use_id and the looked-up building code text as its content

And Claude keeps going. At that point, we can keep calling tools and returning results to Claude until it has what it needs.

Multiple tools: letting Claude pick

One tool is useful, but the interesting part is giving Claude multiple tools and watching it pick which one to use, in what order.

Picture this scenario: you're packing for a three-day trip to Denver, and you want both today's weather and the forecast for the next few days. So we declare two tools instead of one:

typescript
const tools = [
  {
    name: "get_weather",
    description: "Get today's current weather for a city.",
    input_schema: {
      type: "object",
      properties: {
        city: { type: "string", description: "The city to check" }
      },
      required: ["city"]
    }
  },
  {
    name: "get_forecast",
    description: "Get the weather forecast for the next few days for a city.",
    input_schema: {
      type: "object",
      properties: {
        city: { type: "string", description: "The city to check" }
      },
      required: ["city"]
    }
  }
];

The loop is identical to the agent loops we've already seen. The only new piece is a runTool function that dispatches on the tool name with a switch statement — this block of code is just where your code actually runs. It also adds two hardcoded lookups and the opening message so you can run it, and it uses the client from "Your first API call":

typescript
// Two hardcoded lookups. In a real app, these would call a weather service.
const getWeather = (city) => `${city} today: 34F, snow flurries`;
const getForecast = (city) => `${city}, next three days: 38F, 45F, and 52F, sunny`;

const messages = [
  {
    role: "user",
    content:
      "I'm packing for a three-day trip to Denver. What's the weather today and over the next few days?",
  },
];

function runTool(name, input) {
  switch (name) {
    case "get_weather":
      return getWeather(input.city);
    case "get_forecast":
      return getForecast(input.city);
  }
}

while (true) {
  const response = await client.messages.create({
    model: "claude-sonnet-5",
    max_tokens: 1024,
    messages,
    tools,
  });

  if (response.stop_reason !== "tool_use") {
    // Claude is done — this is the final answer
    for (const block of response.content) {
      if (block.type === "text") console.log(block.text);
    }
    break;
  }

  messages.push({ role: "assistant", content: response.content });

  const toolResults = response.content
    .filter((block) => block.type === "tool_use")
    .map((block) => ({
      type: "tool_result",
      tool_use_id: block.id,
      content: runTool(block.name, block.input),
    }));

  messages.push({ role: "user", content: toolResults });
}

And that's the whole pattern. Want a third tool? Add it to the array, add a case to the switch, and you're done.

Run this, and you'll see Claude call get_weather and then get_forecast — sometimes in the same turn, sometimes one after the other. Then it answers: pack layers, expect snow flurries today, warming through the week.

Now notice how Claude chose. It read the descriptions, mapped your prompt to "today's weather" and "the next few days," and picked the right tool for each. That's why your tool descriptions really matter.

The tool runner: skip the boilerplate

You've probably already spotted two red flags with what we just wrote:

  • That's a lot of code for two simple lookups.
  • In a real codebase, you don't want to handwrite JSON schemas for every function you have. It's like writing your code twice.

That's where the tool runner comes in. It ships in beta in the Claude SDKs: TypeScript, Python, Ruby, C#, Go, Java, and PHP. You define each tool once, and the runner handles the entire tool use / tool result loop internally.

In TypeScript, the runner's recommended helper, betaZodTool(), describes each tool with a short schema written in Zod, a TypeScript library for declaring and validating the shape of data. The helper needs Zod 3.25.0 or later, which a fresh install gets you:

bash
npm install zod

Your code shrinks down to: describe the tool, send the prompt, wait for the result. Here's the same two-tool weather demo wired through the tool runner:

typescript
import { betaZodTool } from "@anthropic-ai/sdk/helpers/beta/zod";
import { z } from "zod";

// Wrap the same two lookups we ran by hand, each with a short Zod schema
const weatherTool = betaZodTool({
  name: "get_weather",
  description: "Get today's current weather for a city.",
  inputSchema: z.object({
    city: z.string().describe("The city to check"),
  }),
  run: async ({ city }) => getWeather(city),
});

const forecastTool = betaZodTool({
  name: "get_forecast",
  description: "Get the weather forecast for the next few days for a city.",
  inputSchema: z.object({
    city: z.string().describe("The city to check"),
  }),
  run: async ({ city }) => getForecast(city),
});

const runner = client.beta.messages.toolRunner({
  model: "claude-sonnet-5",
  max_tokens: 1024,
  messages: [
    {
      role: "user",
      content:
        "I'm packing for a three-day trip to Denver. What's the weather today and over the next few days?",
    },
  ],
  tools: [weatherTool, forecastTool],
});

// Await the runner to get the final message after all the tool ping-pong has settled
const finalMessage = await runner;
for (const block of finalMessage.content) {
  if (block.type === "text") console.log(block.text);
}

Same scenario, a fraction of the code:

  • No while loop, no stop reason switch, no manually pushing tool results back into messages — the runner handles all of that.
  • No handwritten JSON schemas, just a short Zod schema per tool, which also validates the input Claude sends.
  • Each run function wraps the same lookup we ran by hand a minute ago.
  • Awaiting the runner returns the final assistant message once everything has settled.

Run it, and you get the same answer.

Real tools wrap your existing code

In real life, your tools wouldn't be hardcoded weather data. They'd wrap actual functions you already have in your application.

Take a compliance review agent: its tools are thin wrappers around lookup_building_code and search_building_code functions that already exist in the codebase. With the tool runner, you wrap each of those functions in a short tool definition with its own Zod schema, and the agent cites specific code sections in every finding it writes:

A compliance review app showing a structural report alongside agent findings, each flagged item citing the specific building code section it checked

Recap

  • Tools give Claude access to your systems. A tool is a function you define and expose; Claude decides when to call it, and your code executes it.
  • Tools are JSON schemas with a name, a description, and an input schema, passed in the request as a tools array.
  • Write specific descriptions. Vague descriptions are the number one reason agents misfire.
  • stop_reason: "tool_use" is your signal to run the tool and feed the result back as a tool result.
  • For multiple tools, dispatch on the tool name. Adding a tool means adding to the array and adding a case.
  • The SDK's tool runner (available in beta across the Claude SDKs) handles the whole loop, and in TypeScript each tool is a short definition with a Zod schema. Or you can run the loop yourself.
  • You execute, or you delegate the loop. At the far end of that spectrum, managed agents delegate the whole agent to Anthropic.