Loading

Your first API call

Lesson 25 min
Loading

Your first API call

Saying hi to Claude might warm your heart, but it's not really useful. In this lesson we'll send Claude something real and get structured insight back — in just under 20 lines of code.

Get set up

First, grab an API key from platform.claude.com. New accounts get a small amount of free credit to test the API, and after that you add credit there, in the Claude Console.

Take the API key and store it in a .env.local file so it stays out of your version control. Hardcoding keys in source files is how they end up leaked on GitHub — keep them in environment files instead.

Next, install the SDK:

npm install @anthropic-ai/sdk

The anatomy of a request

Every API call goes through the messages.create function. You specify three things:

  • A model — which Claude model handles the request
  • A max tokens limit — a cap on how long the response can be
  • A list of messages — objects with either user or assistant roles, structured similarly to how you'd have a conversation with Claude elsewhere

Here's what that looks like in its most basic form:

typescript
import Anthropic from "@anthropic-ai/sdk";

const client = new Anthropic();

const msg = await client.messages.create({
  model: "claude-sonnet-5",
  max_tokens: 2048,
  messages: [{
    role: "user",
    content: "Hello, Claude",
  }],
});

A real example: reviewing buggy code

Let's give Claude something a little more interesting than "hello." We'll point it at some buggy code and ask for a review. Here's the whole thing — one file, about 20 lines of code:

typescript
import Anthropic from "@anthropic-ai/sdk";

const client = new Anthropic();

const buggyCode = `
function add(a, b) {
  return a - b;
}
`;

const response = await client.messages.create({
  model: "claude-sonnet-5",
  max_tokens: 2048,
  system: "You are a terse senior code reviewer. Give feedback in one paragraph.",
  messages: [
    { role: "user", content: `Review this code:\n${buggyCode}` },
  ],
});

for (const block of response.content) {
  if (block.type === "text") {
    console.log(block.text);
  }
}

Two things to notice here:

  1. The system prompt is where you shape the persona. I want a terse senior reviewer, not a chatty one — so I just say that.
  2. The message.content in the response is an array of blocks, not a string. For a basic text reply there's usually just one block of type text, but Claude can return multiple blocks — text, tool calls, thinking — so we always loop and check the type.

Run it, and Claude spots that add is subtracting and tells you in one paragraph. That's it. That's the whole API call.

From script to product

In a real product, this same messages.create shape is the engine behind something like a summarize endpoint. Pull a meeting transcript out of the database, hand it to Claude with a system prompt that says "extract insights and risks," save the result back on the row, and return it to the UI. It's the same call — just wrapped in a route handler.

Recap

  • Your first API call is a messages.create function with a model, a token limit, and messages.
  • Store your API key in a .env.local file to keep it out of version control.
  • Add a system prompt to shape Claude's behavior.
  • The response content is an array of blocks — loop and check each block's type.
  • From here, everything builds on this pattern.